<!-- Copyright 2026 Anthropic PBC -->
<!-- SPDX-License-Identifier: Apache-2.0 -->

# #ci-alerts scrollback (FICTIONAL — test fixture)
[2026-05-05] 🔔 `mq-depth` FIRING → thread: INC-2012
[2026-05-06] 🔔 `ci-disk-pressure-warning` FIRING → auto-resolved 9m later, no action, no incident
[2026-05-07] 🔔 `ci-failure-rate` FIRING → thread: INC-2002
[2026-05-08] 🔔 `runner-capacity` FIRING → thread: INC-2021
[2026-05-10] 🔔 `mq-depth` FIRING → thread: INC-2013
[2026-05-11] 🔔 `artifact-store-errors` FIRING → thread: INC-2043
[2026-05-12] 🔔 `ci-flaky-test` FIRING → thread: INC-2003
[2026-05-13] 🔔 `ci-disk-pressure-warning` FIRING → auto-resolved 9m later, no action, no incident
[2026-05-14] 🔔 `runner-image-pull` FIRING → thread: INC-2022
[2026-05-16] 🔔 `mq-stall` FIRING → thread: INC-2014
[2026-05-17] 🔔 `deploy-error-rate` FIRING → thread: INC-2030
[2026-05-19] 🔔 `ci-disk-pressure-warning` FIRING → auto-resolved 9m later, no action, no incident
[2026-05-21] 🔔 `runner-capacity` FIRING → thread: INC-2023
[2026-05-23] 🔔 `mq-depth` FIRING → thread: INC-2015
[2026-05-24] 🔔 `deploy-error-rate` FIRING → thread: INC-2036
[2026-05-28] 🔔 `runner-orphans` FIRING → thread: INC-2024
[2026-05-30] 🔔 `mq-stall` FIRING → thread: INC-2016
[2026-06-01] 🔔 `deploy-error-rate` FIRING → thread: INC-2037
[2026-06-02] 🔔 `ci-failure-rate` FIRING → thread: INC-2006
[2026-06-03] 🔔 `cert-expiry` FIRING → thread: INC-2045
[2026-06-04] 🔔 `mq-depth` FIRING → thread: INC-2017
[2026-06-05] 🔔 `runner-capacity` FIRING → thread: INC-2025
[2026-06-06] 🔔 `ci-flaky-test` FIRING → thread: INC-2007
[2026-06-07] 🔔 `ci-disk-pressure-warning` FIRING → auto-resolved 9m later, no action, no incident
[2026-06-08] 🔔 `deploy-lag` FIRING → thread: INC-2038
[2026-06-09] 🔔 `mq-depth` FIRING → thread: INC-2018
[2026-06-11] 🔔 `ci-failure-rate` FIRING → thread: INC-2008
[2026-06-12] 🔔 `runner-capacity` FIRING → thread: INC-2026
[2026-06-13] 🔔 `ci-disk-pressure-warning` FIRING → auto-resolved 9m later, no action, no incident
[2026-06-14] 🔔 `deploy-lag` FIRING → thread: INC-2039
[2026-06-15] 🔔 `mq-stall` FIRING → thread: INC-2019
[2026-06-16] 🔔 `exporter-health` FIRING → thread: INC-2046
[2026-06-18] 🔔 `runner-capacity` FIRING → thread: INC-2027
[2026-06-20] 🔔 `deploy-error-rate` FIRING → thread: INC-2040
[2026-06-21] 🔔 `mq-depth` FIRING → thread: INC-2020
[2026-06-22] 🔔 `ci-flaky-test` FIRING → thread: INC-2010
[2026-06-23] 🔔 `ci-disk-pressure-warning` FIRING → auto-resolved 9m later, no action, no incident
[2026-06-24] 🔔 `runner-orphans` FIRING → thread: INC-2028
[2026-06-25] 🔔 `ci-failure-rate` FIRING → thread: INC-2011
[2026-06-28 12:04] 🤖 auto-bisect: trunk failure introduced by PR #8804
[2026-06-29] 🔔 `mq-stall` FIRING → thread: INC-2032
[2026-06-30] 🔔 `runner-capacity` FIRING → thread: INC-2034
[2026-07-01] 🔔 `mq-depth` FIRING → thread: INC-2033
[2026-07-02] 🔔 `runner-orphans` FIRING → thread: INC-2035
[2026-07-03] 🔔 `deploy-error-rate` FIRING → thread: INC-2041
[2026-07-04] 🔔 `runner-orphans` FIRING → thread: INC-2048
[2026-07-05] 🔔 `deploy-lag` FIRING → thread: INC-2042
