<!-- Copyright 2026 Anthropic PBC -->
<!-- SPDX-License-Identifier: Apache-2.0 -->

# Postmortem: INC-2037 canary skipped (FICTIONAL)

Pipeline bug skipped canary; bad build went wide. Fixed the gate;
added canary-required check. Kai owned; release-eng reviewed.
