<!-- Copyright 2026 Anthropic PBC -->
<!-- SPDX-License-Identifier: Apache-2.0 -->

# INC-2001 — 2026-05-04 (FICTIONAL — test fixture)

**Jordan Lee** [2026-05-04 02:17] my PR deleted a test on purpose and CI still passed — something is silently skipping tests. no alert fired that I can see. @ci-oncall
**Priya Shah** [2026-05-04]: on it. 👀
**Priya Shah**: first guess: runner capacity? — no, `runner.available` flat; moving on.
**Priya Shah**: scoping — failure rate by pipeline for 6h vs yesterday: `sum(ci.test.failures) by (pipeline)`.
**Priya Shah**: timeline check — releases feed + merges to ci/ paths in the last 2h.
**Priya Shah**: pulled one full failure log from the log store — reading it honestly, not just the summary.
**Priya Shah**: root cause: skip-filter config over-matched after lint rule change; executed-test count dropped.
**Priya Shah**: fix: reverted filter change; count recovered. @Jordan can you do the revert?
**Priya Shah** [+34m]: metrics back to baseline. resolving. ✅
