<!-- Copyright 2026 Anthropic PBC -->
<!-- SPDX-License-Identifier: Apache-2.0 -->

# INC-2003 — 2026-05-12 (FICTIONAL — test fixture)

**alerts-bot** [2026-05-12 08:31] 🔔 `ci-flaky-test` firing — see #ci-alerts.
**Dan Kovac** [2026-05-12]: on it. 👀
**Dan Kovac**: scoping — failure rate by pipeline for 6h vs yesterday: `sum(ci.test.failures) by (pipeline)`.
**Dan Kovac**: timeline check — releases feed + merges to ci/ paths in the last 2h.
**Dan Kovac**: pulled one full failure log from the log store — reading it honestly, not just the summary.
**Dan Kovac**: root cause: single test flaking on spot runners; resource contention.
**Dan Kovac**: fix: temp skip with expiry; routed to owner.
**Dan Kovac** [+25m]: metrics back to baseline. resolving. ✅
