<!-- Copyright 2026 Anthropic PBC -->
<!-- SPDX-License-Identifier: Apache-2.0 -->

# INC-2004 — 2026-05-18 (FICTIONAL — test fixture)

**Jordan Lee** [2026-05-18 14:38] half the integration tests didn't run on my branch after the regex change; pipelines all green. no alert fired that I can see. @ci-oncall
**Priya Shah** [2026-05-18]: on it. 👀
**Priya Shah**: scoping — failure rate by pipeline for 6h vs yesterday: `sum(ci.test.failures) by (pipeline)`.
**Priya Shah**: timeline check — releases feed + merges to ci/ paths in the last 2h.
**Priya Shah**: pulled one full failure log from the log store — reading it honestly, not just the summary.
**Priya Shah**: root cause: skip-filter over-match again (regex touched).
**Priya Shah**: fix: revert; count recovered. @Jordan can you do the revert?
**Priya Shah** [+22m]: metrics back to baseline. resolving. ✅
