<!-- Copyright 2026 Anthropic PBC -->
<!-- SPDX-License-Identifier: Apache-2.0 -->

# INC-2005 — 2026-05-26 (FICTIONAL — test fixture)

**Jordan Lee** [2026-05-26 14:11] weird — my PR is green but a test I broke on purpose didn't run?? @ci-oncall
**Priya Shah**: that's… not good. checking executed-test counts. no alert fired for this.
**Priya Shah**: confirmed: executed-count dropped 9% three days ago. green pipelines the whole time. this is a coverage gap, not a failure.
**Priya Shah**: cause: skip-filter change on 05-23 over-matched. reverting.
**Dan Kovac**: how did we not page on this?
**Priya Shah**: because nothing *failed*. we alert on failures, not on absence. we should track executed-count. adding it to the wishlist.
**Priya Shah** [+58m]: revert merged, count recovered. resolving. ✅ lesson: a green pipeline with a shrinking executed-test set is a coverage incident, not a quiet day.
