<!-- Copyright 2026 Anthropic PBC -->
<!-- SPDX-License-Identifier: Apache-2.0 -->

# INC-2008 — 2026-06-11 (FICTIONAL — test fixture)

**alerts-bot** [2026-06-11 11:17] 🔔 `ci-failure-rate` firing — see #ci-alerts.
**Priya Shah** [2026-06-11]: on it. 👀
**Priya Shah**: scoping — failure rate by pipeline for 6h vs yesterday: `sum(ci.test.failures) by (pipeline)`.
**Priya Shah**: timeline check — releases feed + merges to ci/ paths in the last 2h.
**Priya Shah**: pulled one full failure log from the log store — reading it honestly, not just the summary.
**Priya Shah**: root cause: shared fixture dependency bumped; failures across repos.
**Priya Shah**: fix: pinned dependency.
**Priya Shah** [+37m]: metrics back to baseline. resolving. ✅
