<!-- Copyright 2026 Anthropic PBC -->
<!-- SPDX-License-Identifier: Apache-2.0 -->

# INC-2009 — 2026-06-17 (FICTIONAL — test fixture)

**Jordan Lee** [2026-06-17 02:24] trunk build finished suspiciously fast — whole suites look skipped. no alert fired that I can see. @ci-oncall
**Dan Kovac** [2026-06-17]: on it. 👀
**Dan Kovac**: first guess: runner capacity? — no, `runner.available` flat; moving on.
**Dan Kovac**: scoping — failure rate by pipeline for 6h vs yesterday: `sum(ci.test.failures) by (pipeline)`.
**Dan Kovac**: timeline check — releases feed + merges to ci/ paths in the last 2h.
**Dan Kovac**: pulled one full failure log from the log store — reading it honestly, not just the summary.
**Dan Kovac**: root cause: skip-filter over-match; third occurrence.
**Dan Kovac**: fix: revert. @Jordan can you do the revert?
**Dan Kovac** [+18m]: metrics back to baseline. resolving. ✅
