<!-- Copyright 2026 Anthropic PBC -->
<!-- SPDX-License-Identifier: Apache-2.0 -->

# INC-2010 — 2026-06-22 (FICTIONAL — test fixture)

**alerts-bot** [2026-06-22 08:31] 🔔 `ci-flaky-test` firing — see #ci-alerts.
**Priya Shah** [2026-06-22]: on it. 👀
**Priya Shah**: scoping — failure rate by pipeline for 6h vs yesterday: `sum(ci.test.failures) by (pipeline)`.
**Priya Shah**: timeline check — releases feed + merges to ci/ paths in the last 2h.
**Priya Shah**: pulled one full failure log from the log store — reading it honestly, not just the summary.
**Priya Shah**: root cause: flaky auth test, issuer sandbox slow.
**Priya Shah**: fix: skip with expiry.
**Priya Shah** [+15m]: metrics back to baseline. resolving. ✅
