<!-- Copyright 2026 Anthropic PBC -->
<!-- SPDX-License-Identifier: Apache-2.0 -->

# INC-2011 — 2026-06-25 (FICTIONAL — test fixture)

**alerts-bot** [2026-06-25 14:38] 🔔 `ci-failure-rate` firing — see #ci-alerts.
**Priya Shah** [2026-06-25]: on it. 👀
**Priya Shah**: scoping — failure rate by pipeline for 6h vs yesterday: `sum(ci.test.failures) by (pipeline)`.
**Priya Shah**: timeline check — releases feed + merges to ci/ paths in the last 2h.
**Priya Shah**: pulled one full failure log from the log store — reading it honestly, not just the summary.
**Priya Shah**: root cause: runner image update env regression (second time).
**Priya Shah**: fix: pin image.
**Priya Shah** [+26m]: metrics back to baseline. resolving. ✅
