<!-- Copyright 2026 Anthropic PBC -->
<!-- SPDX-License-Identifier: Apache-2.0 -->

# INC-2012 — 2026-05-05 (FICTIONAL — test fixture)

**alerts-bot** [2026-05-05 22:45] 🔔 `mq-depth` firing — see #ci-alerts.
**Priya Shah** [2026-05-05]: on it. 👀
**Priya Shah**: `mq.depth` panel + coordinator logs: `grep 'lease\|lock' coordinator.log`.
**Priya Shah**: checked whether a deploy touched the coordinator in the window (releases feed).
**Priya Shah**: root cause: queue stalled: lock contention in coordinator after burst.
**Priya Shah**: fix: restarted coordinator; drained.
**Priya Shah** [+44m]: metrics back to baseline. resolving. ✅
