<!-- Copyright 2026 Anthropic PBC -->
<!-- SPDX-License-Identifier: Apache-2.0 -->

# INC-2013 — 2026-05-10 (FICTIONAL — test fixture)

**alerts-bot** [2026-05-10 16:52] 🔔 `mq-depth` firing — see #ci-alerts.
**Priya Shah** [2026-05-10]: on it. 👀
**Priya Shah**: first guess: upstream CI slow? — no, pipeline durations normal; looking at the coordinator.
**Priya Shah**: `mq.depth` panel + coordinator logs: `grep 'lease\|lock' coordinator.log`.
**Priya Shah**: checked whether a deploy touched the coordinator in the window (releases feed).
**Priya Shah**: root cause: queue depth growing: giant PR serialized batches.
**Priya Shah**: fix: split batch config.
**Priya Shah** [+29m]: metrics back to baseline. resolving. ✅
