<!-- Copyright 2026 Anthropic PBC -->
<!-- SPDX-License-Identifier: Apache-2.0 -->

# INC-2014 — 2026-05-16 (FICTIONAL — test fixture)

**alerts-bot** [2026-05-16 22:40] 🔔 `mq-stall` firing.
**Dan Kovac**: queue frozen 25m. one PR retrying a semantic conflict in a loop — coordinator keeps requeueing it.
**Dan Kovac**: CODEOWNERS says /merge-queue/ is @build-tools but honestly @infra-runtime always ends up fixing these. Priya, around?
**Priya Shah**: yep. evict the PR, then cap retries at 3 — patch incoming.
**Dan Kovac** [+52m]: evicted, queue draining, retry cap merged. ✅
