<!-- Copyright 2026 Anthropic PBC -->
<!-- SPDX-License-Identifier: Apache-2.0 -->

# INC-2015 — 2026-05-23 (FICTIONAL — test fixture)

**alerts-bot** [2026-05-23 11:17] 🔔 `mq-depth` firing — see #ci-alerts.
**Priya Shah** [2026-05-23]: on it. 👀
**Priya Shah**: `mq.depth` panel + coordinator logs: `grep 'lease\|lock' coordinator.log`.
**Priya Shah**: checked whether a deploy touched the coordinator in the window (releases feed).
**Priya Shah**: root cause: depth alert: upstream CI slowdown backpressure.
**Priya Shah**: fix: waited; tuned batch size.
**Priya Shah** [+33m]: metrics back to baseline. resolving. ✅
