<!-- Copyright 2026 Anthropic PBC -->
<!-- SPDX-License-Identifier: Apache-2.0 -->

# INC-2016 — 2026-05-30 (FICTIONAL — test fixture)

**alerts-bot** [2026-05-30 22:24] 🔔 `mq-stall` firing — see #ci-alerts.
**Priya Shah** [2026-05-30]: on it. 👀
**Priya Shah**: `mq.depth` panel + coordinator logs: `grep 'lease\|lock' coordinator.log`.
**Priya Shah**: checked whether a deploy touched the coordinator in the window (releases feed).
**Priya Shah**: root cause: coordinator deploy left stale lease; queue frozen.
**Priya Shah**: fix: cleared lease.
**Priya Shah** [+27m]: metrics back to baseline. resolving. ✅
