<!-- Copyright 2026 Anthropic PBC -->
<!-- SPDX-License-Identifier: Apache-2.0 -->

# INC-2017 — 2026-06-04 (FICTIONAL — test fixture)

**alerts-bot** [2026-06-04 13:31] 🔔 `mq-depth` firing — see #ci-alerts.
**Mel Ortiz** [2026-06-04]: on it. 👀
**Mel Ortiz**: first guess: upstream CI slow? — no, pipeline durations normal; looking at the coordinator.
**Mel Ortiz**: `mq.depth` panel + coordinator logs: `grep 'lease\|lock' coordinator.log`.
**Mel Ortiz**: checked whether a deploy touched the coordinator in the window (releases feed).
**Mel Ortiz**: root cause: depth growth from mass-retry storm after infra blip.
**Mel Ortiz**: fix: paused retries; drained.
**Mel Ortiz** [+38m]: metrics back to baseline. resolving. ✅
