<!-- Copyright 2026 Anthropic PBC -->
<!-- SPDX-License-Identifier: Apache-2.0 -->

# INC-2018 — 2026-06-09 (FICTIONAL — test fixture)

**alerts-bot** [2026-06-09 08:38] 🔔 `mq-depth` firing — see #ci-alerts.
**Priya Shah** [2026-06-09]: on it. 👀
**Priya Shah**: `mq.depth` panel + coordinator logs: `grep 'lease\|lock' coordinator.log`.
**Priya Shah**: checked whether a deploy touched the coordinator in the window (releases feed).
**Priya Shah**: root cause: slow drain overnight; capacity dip.
**Priya Shah**: fix: noted; auto-recovered.
**Priya Shah** [+12m]: metrics back to baseline. resolving. ✅
