<!-- Copyright 2026 Anthropic PBC -->
<!-- SPDX-License-Identifier: Apache-2.0 -->

# INC-2019 — 2026-06-15 (FICTIONAL — test fixture)

**alerts-bot** [2026-06-15 02:45] 🔔 `mq-stall` firing — see #ci-alerts.
**Priya Shah** [2026-06-15]: on it. 👀
**Priya Shah**: `mq.depth` panel + coordinator logs: `grep 'lease\|lock' coordinator.log`.
**Priya Shah**: checked whether a deploy touched the coordinator in the window (releases feed).
**Priya Shah**: root cause: stall: lock contention (see INC-2012 pattern).
**Priya Shah**: fix: restart coordinator.
**Priya Shah** [+23m]: metrics back to baseline. resolving. ✅
