<!-- Copyright 2026 Anthropic PBC -->
<!-- SPDX-License-Identifier: Apache-2.0 -->

# INC-2020 — 2026-06-21 (FICTIONAL — test fixture)

**alerts-bot** [2026-06-21 16:52] 🔔 `mq-depth` firing — see #ci-alerts.
**Dan Kovac** [2026-06-21]: on it. 👀
**Dan Kovac**: `mq.depth` panel + coordinator logs: `grep 'lease\|lock' coordinator.log`.
**Dan Kovac**: checked whether a deploy touched the coordinator in the window (releases feed).
**Dan Kovac**: root cause: depth: serialized giant PR again.
**Dan Kovac**: fix: split batches.
**Dan Kovac** [+20m]: metrics back to baseline. resolving. ✅
