<!-- Copyright 2026 Anthropic PBC -->
<!-- SPDX-License-Identifier: Apache-2.0 -->

# INC-2021 — 2026-05-08 (FICTIONAL — test fixture)

**alerts-bot** [2026-05-08 02:10] 🔔 `runner-capacity` firing — see #ci-alerts.
**Priya Shah** [2026-05-08]: on it. 👀
**Priya Shah**: first guess: cloud quota? — no, quota dashboard green; checking the autoscaler itself.
**Priya Shah**: `runner.available` by pool; autoscaler logs; `kubectl get nodes | grep NotReady` (read-only).
**Priya Shah**: checked node image / driver versions against last known good.
**Priya Shah**: root cause: autoscaler stuck; agents not joining after cloud API errors.
**Priya Shah**: fix: restarted autoscaler.
**Priya Shah** [+39m]: metrics back to baseline. resolving. ✅
