<!-- Copyright 2026 Anthropic PBC -->
<!-- SPDX-License-Identifier: Apache-2.0 -->

# INC-2023 — 2026-05-21 (FICTIONAL — test fixture)

**alerts-bot** [2026-05-21 02:24] 🔔 `runner-capacity` firing — see #ci-alerts.
**Dan Kovac** [2026-05-21]: on it. 👀
**Dan Kovac**: `runner.available` by pool; autoscaler logs; `kubectl get nodes | grep NotReady` (read-only).
**Dan Kovac**: checked node image / driver versions against last known good.
**Dan Kovac**: root cause: node pool exhausted during release week.
**Dan Kovac**: fix: scaled pool.
**Dan Kovac** [+28m]: metrics back to baseline. resolving. ✅
