<!-- Copyright 2026 Anthropic PBC -->
<!-- SPDX-License-Identifier: Apache-2.0 -->

# INC-2024 — 2026-05-28 (FICTIONAL — test fixture)

**alerts-bot** [2026-05-28 08:31] 🔔 `runner-orphans` firing — see #ci-alerts.
**Priya Shah** [2026-05-28]: on it. 👀
**Priya Shah**: `runner.available` by pool; autoscaler logs; `kubectl get nodes | grep NotReady` (read-only).
**Priya Shah**: checked node image / driver versions against last known good.
**Priya Shah**: root cause: orphaned agents accumulating slowly.
**Priya Shah**: fix: reaped; fixed teardown.
**Priya Shah** [+16m]: metrics back to baseline. resolving. ✅
