<!-- Copyright 2026 Anthropic PBC -->
<!-- SPDX-License-Identifier: Apache-2.0 -->

# INC-2025 — 2026-06-05 (FICTIONAL — test fixture)

**alerts-bot** [2026-06-05 14:38] 🔔 `runner-capacity` firing — see #ci-alerts.
**Mel Ortiz** [2026-06-05]: on it. 👀
**Mel Ortiz**: first guess: cloud quota? — no, quota dashboard green; checking the autoscaler itself.
**Mel Ortiz**: `runner.available` by pool; autoscaler logs; `kubectl get nodes | grep NotReady` (read-only).
**Mel Ortiz**: checked node image / driver versions against last known good.
**Mel Ortiz**: root cause: kernel update broke cgroup limits on one pool.
**Mel Ortiz**: fix: rolled back node image.
**Mel Ortiz** [+55m]: metrics back to baseline. resolving. ✅
