<!-- Copyright 2026 Anthropic PBC -->
<!-- SPDX-License-Identifier: Apache-2.0 -->

# INC-2026 — 2026-06-12 (FICTIONAL — test fixture)

**alerts-bot** [2026-06-12 22:45] 🔔 `runner-capacity` firing — see #ci-alerts.
**Priya Shah** [2026-06-12]: on it. 👀
**Priya Shah**: `runner.available` by pool; autoscaler logs; `kubectl get nodes | grep NotReady` (read-only).
**Priya Shah**: checked node image / driver versions against last known good.
**Priya Shah**: root cause: autoscaler stuck again (cloud API errors).
**Priya Shah**: fix: restart; added retry.
**Priya Shah** [+24m]: metrics back to baseline. resolving. ✅
