<!-- Copyright 2026 Anthropic PBC -->
<!-- SPDX-License-Identifier: Apache-2.0 -->

# INC-2028 — 2026-06-24 (FICTIONAL — test fixture)

**alerts-bot** [2026-06-24 08:10] 🔔 `runner-orphans` firing — see #ci-alerts.
**Dan Kovac** [2026-06-24]: on it. 👀
**Dan Kovac**: `runner.available` by pool; autoscaler logs; `kubectl get nodes | grep NotReady` (read-only).
**Dan Kovac**: checked node image / driver versions against last known good.
**Dan Kovac**: root cause: orphaned agents after spot reclaim.
**Dan Kovac**: fix: reaped.
**Dan Kovac** [+14m]: metrics back to baseline. resolving. ✅
