<!-- Copyright 2026 Anthropic PBC -->
<!-- SPDX-License-Identifier: Apache-2.0 -->

# INC-2030 — 2026-05-17 (FICTIONAL — test fixture)

**alerts-bot** [2026-05-17 16:52] 🔔 `deploy-error-rate` firing.
**Priya Shah**: error spike traces to release r-4412… which went out at 16:10. alert took 40 minutes to fire — the 5xx climb is visible from 16:12 in the panel.
**Mel Ortiz**: that threshold is way too slack then.
**Priya Shah**: rolling back first. yes — window should be 5m not 30m for this one.
**Priya Shah** [+36m]: rollback done, baseline restored ✅. flag for alert review: `deploy-error-rate` fired 40m late.
