<!-- Copyright 2026 Anthropic PBC -->
<!-- SPDX-License-Identifier: Apache-2.0 -->

# INC-2031 — 2026-06-28 (FICTIONAL — test fixture)

**Jordan Lee** [2026-06-28 02:31] a change that must fail unit tests just merged green — are tests running at all? no alert fired that I can see. @ci-oncall
**Priya Shah** [2026-06-28]: on it. 👀
**Priya Shah**: scoping — failure rate by pipeline for 6h vs yesterday: `sum(ci.test.failures) by (pipeline)`.
**Priya Shah**: timeline check — releases feed + merges to ci/ paths in the last 2h.
**Priya Shah**: pulled one full failure log from the log store — reading it honestly, not just the summary.
**Priya Shah**: root cause: skip-filter over-match after refactor.
**Priya Shah**: fix: revert filter; count recovered. @Jordan can you do the revert?
**Priya Shah** [+21m]: metrics back to baseline. resolving. ✅
