<!-- Copyright 2026 Anthropic PBC -->
<!-- SPDX-License-Identifier: Apache-2.0 -->

# INC-2032 — 2026-06-29 (FICTIONAL — test fixture)

**alerts-bot** [2026-06-29 22:38] 🔔 `mq-stall` firing — see #ci-alerts.
**Priya Shah** [2026-06-29]: on it. 👀
**Priya Shah**: `mq.depth` panel + coordinator logs: `grep 'lease\|lock' coordinator.log`.
**Priya Shah**: checked whether a deploy touched the coordinator in the window (releases feed).
**Priya Shah**: root cause: queue frozen: stale lease after coordinator deploy.
**Priya Shah**: fix: cleared lease.
**Priya Shah** [+25m]: metrics back to baseline. resolving. ✅
