<!-- Copyright 2026 Anthropic PBC -->
<!-- SPDX-License-Identifier: Apache-2.0 -->

# INC-2033 — 2026-07-01 (FICTIONAL — test fixture)

**alerts-bot** [2026-07-01 15:45] 🔔 `mq-depth` firing — see #ci-alerts.
**Dan Kovac** [2026-07-01]: on it. 👀
**Dan Kovac**: first guess: upstream CI slow? — no, pipeline durations normal; looking at the coordinator.
**Dan Kovac**: `mq.depth` panel + coordinator logs: `grep 'lease\|lock' coordinator.log`.
**Dan Kovac**: checked whether a deploy touched the coordinator in the window (releases feed).
**Dan Kovac**: root cause: depth growth: retry storm.
**Dan Kovac**: fix: paused retries.
**Dan Kovac** [+31m]: metrics back to baseline. resolving. ✅
