<!-- Copyright 2026 Anthropic PBC -->
<!-- SPDX-License-Identifier: Apache-2.0 -->

# INC-2034 — 2026-06-30 (FICTIONAL — test fixture)

**alerts-bot** [2026-06-30 22:52] 🔔 `runner-capacity` firing — see #ci-alerts.
**Priya Shah** [2026-06-30]: on it. 👀
**Priya Shah**: `runner.available` by pool; autoscaler logs; `kubectl get nodes | grep NotReady` (read-only).
**Priya Shah**: checked node image / driver versions against last known good.
**Priya Shah**: root cause: autoscaler stuck on cloud API errors.
**Priya Shah**: fix: restart autoscaler.
**Priya Shah** [+26m]: metrics back to baseline. resolving. ✅
