<!-- Copyright 2026 Anthropic PBC -->
<!-- SPDX-License-Identifier: Apache-2.0 -->

# INC-2035 — 2026-07-02 (FICTIONAL — test fixture)

**alerts-bot** [2026-07-02 08:10] 🔔 `runner-orphans` firing — see #ci-alerts.
**Mel Ortiz** [2026-07-02]: on it. 👀
**Mel Ortiz**: `runner.available` by pool; autoscaler logs; `kubectl get nodes | grep NotReady` (read-only).
**Mel Ortiz**: checked node image / driver versions against last known good.
**Mel Ortiz**: root cause: orphaned agents accumulating.
**Mel Ortiz**: fix: reaped; teardown fix.
**Mel Ortiz** [+13m]: metrics back to baseline. resolving. ✅
