<!-- Copyright 2026 Anthropic PBC -->
<!-- SPDX-License-Identifier: Apache-2.0 -->

# INC-2036 — 2026-05-24 (FICTIONAL — test fixture)

**alerts-bot** [2026-05-24 11:17] 🔔 `deploy-error-rate` firing — see #ci-alerts.
**Priya Shah** [2026-05-24]: on it. 👀
**Priya Shah**: error rate by release tag; diffed the release against previous; checked canary results in the pipeline.
**Priya Shah**: root cause: config-only deploy flipped feature flag default.
**Priya Shah**: fix: reverted config. @Jordan can you do the revert?
**Priya Shah** [+21m]: metrics back to baseline. resolving. ✅
