<!-- Copyright 2026 Anthropic PBC -->
<!-- SPDX-License-Identifier: Apache-2.0 -->

# INC-2037 — 2026-06-01 (FICTIONAL — test fixture)

**alerts-bot** [2026-06-01 02:24] 🔔 `deploy-error-rate` firing — see #ci-alerts.
**Kai Chen** [2026-06-01]: on it. 👀
**Kai Chen**: first guess: flaky canary? — no, canary genuinely passed; diffing the release.
**Kai Chen**: error rate by release tag; diffed the release against previous; checked canary results in the pipeline.
**Kai Chen**: root cause: canary skipped by pipeline bug; bad build went wide.
**Kai Chen**: fix: rollback; fixed pipeline gate.
**Kai Chen** [+44m]: metrics back to baseline. resolving. ✅
