<!-- Copyright 2026 Anthropic PBC -->
<!-- SPDX-License-Identifier: Apache-2.0 -->

# INC-2039 — 2026-06-14 (FICTIONAL — test fixture)

**alerts-bot** [2026-06-14 14:38] 🔔 `deploy-lag` firing — see #ci-alerts.
**Priya Shah** [2026-06-14]: on it. 👀
**Priya Shah**: error rate by release tag; diffed the release against previous; checked canary results in the pipeline.
**Priya Shah**: root cause: migration step slow; deploys queued behind it.
**Priya Shah**: fix: split migration.
**Priya Shah** [+31m]: metrics back to baseline. resolving. ✅
