<!-- Copyright 2026 Anthropic PBC -->
<!-- SPDX-License-Identifier: Apache-2.0 -->

# INC-2040 — 2026-06-20 (FICTIONAL — test fixture)

**alerts-bot** [2026-06-20 22:45] 🔔 `deploy-error-rate` firing — see #ci-alerts.
**Dan Kovac** [2026-06-20]: on it. 👀
**Dan Kovac**: error rate by release tag; diffed the release against previous; checked canary results in the pipeline.
**Dan Kovac**: root cause: rollback itself failed: schema already migrated.
**Dan Kovac**: fix: fixed-forward.
**Dan Kovac** [+57m]: metrics back to baseline. resolving. ✅
