<!-- Copyright 2026 Anthropic PBC -->
<!-- SPDX-License-Identifier: Apache-2.0 -->

# INC-2043 — 2026-05-11 (FICTIONAL — test fixture)

**alerts-bot** [2026-05-11 08:17] 🔔 `artifact-store-errors` firing — see #ci-alerts.
**Priya Shah** [2026-05-11]: on it. 👀
**Priya Shah**: poked around — this one didn't match our usual patterns.
**Priya Shah**: root cause: artifact store cleanup job deleted fresh cache entries.
**Priya Shah**: fix: fixed retention rule.
**Priya Shah** [+33m]: metrics back to baseline. resolving. ✅
