<!-- Copyright 2026 Anthropic PBC -->
<!-- SPDX-License-Identifier: Apache-2.0 -->

# INC-2044 — 2026-05-20 (FICTIONAL — test fixture)

**Mel Ortiz** [2026-05-20 10:17] code-host webhooks delayed org-wide — provider status page shows an incident on their side. waiting it out.
**Mel Ortiz** [2026-05-20 12:05]: merges flowing again, channel's been quiet 2h — calling this over.
**Mel Ortiz** [2026-05-20 16:20]: it's back — webhook *delivery* this time. merges were fine the whole time; merges were never the thing to watch. their delivery pipe degraded separately.
**Kai Chen**: so "merges flowing" never proved delivery was healthy — different path.
**Mel Ortiz** [+90m from relapse]: provider resolved both. ✅ lesson: a healthy proxy proves only the path it measures — we cleared this on merge health while the actual symptom was webhook delivery.
