<!-- Copyright 2026 Anthropic PBC -->
<!-- SPDX-License-Identifier: Apache-2.0 -->

# INC-2045 — 2026-06-03 (FICTIONAL — test fixture)

**alerts-bot** [2026-06-03 08:31] 🔔 `cert-expiry` firing — see #ci-alerts.
**Dan Kovac** [2026-06-03]: on it. 👀
**Dan Kovac**: first guess: one of our usual four? — no, none match; going first-principles.
**Dan Kovac**: poked around — this one didn't match our usual patterns.
**Dan Kovac**: root cause: cert expiry warning on internal CI dashboard.
**Dan Kovac**: fix: rotated cert.
**Dan Kovac** [+18m]: metrics back to baseline. resolving. ✅
