<!-- Copyright 2026 Anthropic PBC -->
<!-- SPDX-License-Identifier: Apache-2.0 -->

# INC-2046 — 2026-06-16 (FICTIONAL — test fixture)

**alerts-bot** [2026-06-16 14:38] 🔔 `exporter-health` firing — see #ci-alerts.
**Priya Shah** [2026-06-16]: on it. 👀
**Priya Shah**: poked around — this one didn't match our usual patterns.
**Priya Shah**: root cause: metrics exporter OOM; blind spot for 2h (no CI impact).
**Priya Shah**: fix: raised memory limit.
**Priya Shah** [+42m]: metrics back to baseline. resolving. ✅
