<!-- Copyright 2026 Anthropic PBC -->
<!-- SPDX-License-Identifier: Apache-2.0 -->

# INC-2047 — 2026-06-27 (FICTIONAL — test fixture)

**Sam Wu** [2026-06-27 08:45] docs build is red on main since this morning. no alert fired that I can see. @ci-oncall
**Kai Chen** [2026-06-27]: on it. 👀
**Kai Chen**: poked around — this one didn't match our usual patterns.
**Kai Chen**: root cause: docs build broken by markdown lint version.
**Kai Chen**: fix: pinned linter.
**Kai Chen** [+22m]: metrics back to baseline. resolving. ✅
**Kai Chen**: note for next time: dev report
